**CRITICAL: You MUST complete these steps in order. Do not skip ahead to writing code.**

If you need to fill out a PDF form, first check to see if the PDF has fillable form fields. Run this script from this file's directory:
 `python scripts/check_fillable_fields.py <file.pdf>`, and depending on the result go to either the "Fillable fields" or "Non-fillable fields" and follow those instructions.

# Fillable fields
If the PDF has fillable form fields:
- Run this script from this file's directory: `python scripts/extract_form_field_info.py <input.pdf> <field_info.json>`. It will create a JSON file with a list of fields in this format:
```
[
  {
    "field_id": (unique ID for the field),
    "page": (page number, 1-based),
    "rect": ([left, bottom, right, top] bounding box in PDF coordinates, y=0 is the bottom of the page),
    "type": ("text", "checkbox", "radio_group", or "choice"),
  },
  // Checkboxes have "checked_value" and "unchecked_value" properties:
  {
    "field_id": (unique ID for the field),
    "page": (page number, 1-based),
    "type": "checkbox",
    "checked_value": (Set the field to this value to check the checkbox),
    "unchecked_value": (Set the field to this value to uncheck the checkbox),
  },
  // Radio groups have a "radio_options" list with the possible choices.
  {
    "field_id": (unique ID for the field),
    "page": (page number, 1-based),
    "type": "radio_group",
    "radio_options": [
      {
        "value": (set the field to this value to select this radio option),
        "rect": (bounding box for the radio button for this option)
      },
      // Other radio options
    ]
  },
  // Multiple choice fields have a "choice_options" list with the possible choices:
  {
    "field_id": (unique ID for the field),
    "page": (page number, 1-based),
    "type": "choice",
    "choice_options": [
      {
        "value": (set the field to this value to select this option),
        "text": (display text of the option)
      },
      // Other choice options
    ],
  }
]
```
- Convert the PDF to PNGs (one image for each page) with this script (run from this file's directory):
`python scripts/convert_pdf_to_images.py <file.pdf> <output_directory>`
Then analyze the images to determine the purpose of each form field (make sure to convert the bounding box PDF coordinates to image coordinates).
- Create a `field_values.json` file in this format with the values to be entered for each field:
```
[
  {
    "field_id": "last_name", // Must match the field_id from `extract_form_field_info.py`
    "description": "The user's last name",
    "page": 1, // Must match the "page" value in field_info.json
    "value": "Simpson"
  },
  {
    "field_id": "Checkbox12",
    "description": "Checkbox to be checked if the user is 18 or over",
    "page": 1,
    "value": "/On" // If this is a checkbox, use its "checked_value" value to check it. If it's a radio button group, use one of the "value" values in "radio_options".
  },
  // more fields
]
```
- Run the `fill_fillable_fields.py` script from this file's directory to create a filled-in PDF:
`python scripts/fill_fillable_fields.py <input pdf> <field_values.json> <output pdf>`
This script will verify that the field IDs and values you provide are valid; if it prints error messages, correct the appropriate fields and try again.

# Non-fillable fields
If the PDF doesn't have fillable form fields, you'll add text annotations. First try to extract coordinates from the PDF structure (more accurate), then fall back to visual estimation if needed.

## Step 1: Try Structure Extraction First

Run this script to extract text labels, lines, and checkboxes with their exact PDF coordinates:
`python scripts/extract_form_structure.py <input.pdf> form_structure.json`

This creates a JSON file containing:
- **labels**: Every text element with exact coordinates (x0, top, x1, bottom in PDF points)
- **lines**: Horizontal lines that define row boundaries
- **checkboxes**: Small square rectangles that are checkboxes (with center coordinates)
- **row_boundaries**: Row top/bottom positions calculated from horizontal lines

**Check the results**: If `form_structure.json` has meaningful labels (text elements that correspond to form fields), use **Approach A: Structure-Based Coordinates**. If the PDF is scanned/image-based and has few or no labels, use **Approach B: Visual Estimation**.

---

## Approach A: Structure-Based Coordinates (Preferred)

Use this when `extract_form_structure.py` found text labels in the PDF.

### A.1: Analyze the Structure

Read form_structure.json and identify:

1. **Label groups**: Adjacent text elements that form a single label (e.g., "Last" + "Name")
2. **Row structure**: Labels with similar `top` values are in the same row
3. **Field columns**: Entry areas start after label ends (x0 = label.x1 + gap)
4. **Checkboxes**: Use the checkbox coordinates directly from the structure

**Coordinate system**: PDF coordinates where y=0 is at TOP of page, y increases downward.

### A.2: Check for Missing Elements

The structure extraction may not detect all form elements. Common cases:
- **Circular checkboxes**: Only square rectangles are detected as checkboxes
- **Complex graphics**: Decorative elements or non-standard form controls
- **Faded or light-colored elements**: May not be extracted

If you see form fields in the PDF images that aren't in form_structure.json, you'll need to use **visual analysis** for those specific fields (see "Hybrid Approach" below).

### A.3: Create fields.json with PDF Coordinates

For each field, calculate entry coordinates from the extracted structure:

**Text fields:**
- entry x0 = label x1 + 5 (small gap after label)
- entry x1 = next label's x0, or row boundary
- entry top = same as label top
- entry bottom = row boundary line below, or label bottom + row_height

**Checkboxes:**
- Use the checkbox rectangle coordinates directly from form_structure.json
- entry_bounding_box = [checkbox.x0, checkbox.top, checkbox.x1, checkbox.bottom]

Create fields.json using `pdf_width` and `pdf_height` (signals PDF coordinates):
```json
{
  "pages": [
    {"page_number": 1, "pdf_width": 612, "pdf_height": 792}
  ],
  "form_fields": [
    {
      "page_number": 1,
      "description": "Last name entry field",
      "field_label": "Last Name",
      "label_bounding_box": [43, 63, 87, 73],
      "entry_bounding_box": [92, 63, 260, 79],
      "entry_text": {"text": "Smith", "font_size": 10}
    },
    {
      "page_number": 1,
      "description": "US Citizen Yes checkbox",
      "field_label": "Yes",
      "label_bounding_box": [260, 200, 280, 210],
      "entry_bounding_box": [285, 197, 292, 205],
      "entry_text": {"text": "X"}
    }
  ]
}
```

**Important**: Use `pdf_width`/`pdf_height` and coordinates directly from form_structure.json.

### A.4: Validate Bounding Boxes

Before filling, check your bounding boxes for errors:
`python scripts/check_bounding_boxes.py fields.json`

This checks for intersecting bounding boxes and entry boxes that are too small for the font size. Fix any reported errors before filling.

---

## Approach B: Visual Estimation (Fallback)

Use this when the PDF is scanned/image-based and structure extraction found no usable text labels (e.g., all text shows as "(cid:X)" patterns).

### B.1: Convert PDF to Images

`python scripts/convert_pdf_to_images.py <input.pdf> <images_dir/>`

### B.2: Initial Field Identification

Examine each page image to identify form sections and get **rough estimates** of field locations:
- Form field labels and their approximate positions
- Entry areas (lines, boxes, or blank spaces for text input)
- Checkboxes and their approximate locations

For each field, note approximate pixel coordinates (they don't need to be precise yet).

### B.3: Zoom Refinement (CRITICAL for accuracy)

For each field, crop a region around the estimated position to refine coordinates precisely.

**Create a zoomed crop using ImageMagick:**
```bash
magick <page_image> -crop <width>x<height>+<x>+<y> +repage <crop_output.png>
```

Where:
- `<x>, <y>` = top-left corner of crop region (use your rough estimate minus padding)
- `<width>, <height>` = size of crop region (field area plus ~50px padding on each side)

**Example:** To refine a "Name" field estimated around (100, 150):
```bash
magick images_dir/page_1.png -crop 300x80+50+120 +repage crops/name_field.png
```

(Note: if the `magick` command isn't available, try `convert` with the same arguments).

**Examine the cropped image** to determine precise coordinates:
1. Identify the exact pixel where the entry area begins (after the label)
2. Identify where the entry area ends (before next field or edge)
3. Identify the top and bottom of the entry line/box

**Convert crop coordinates back to full image coordinates:**
- full_x = crop_x + crop_offset_x
- full_y = crop_y + crop_offset_y

Example: If the crop started at (50, 120) and the entry box starts at (52, 18) within the crop:
- entry_x0 = 52 + 50 = 102
- entry_top = 18 + 120 = 138

**Repeat for each field**, grouping nearby fields into single crops when possible.

### B.4: Create fields.json with Refined Coordinates

Create fields.json using `image_width` and `image_height` (signals image coordinates):
```json
{
  "pages": [
    {"page_number": 1, "image_width": 1700, "image_height": 2200}
  ],
  "form_fields": [
    {
      "page_number": 1,
      "description": "Last name entry field",
      "field_label": "Last Name",
      "label_bounding_box": [120, 175, 242, 198],
      "entry_bounding_box": [255, 175, 720, 218],
      "entry_text": {"text": "Smith", "font_size": 10}
    }
  ]
}
```

**Important**: Use `image_width`/`image_height` and the refined pixel coordinates from the zoom analysis.

### B.5: Validate Bounding Boxes

Before filling, check your bounding boxes for errors:
`python scripts/check_bounding_boxes.py fields.json`

This checks for intersecting bounding boxes and entry boxes that are too small for the font size. Fix any reported errors before filling.

---

## Hybrid Approach: Structure + Visual

Use this when structure extraction works for most fields but misses some elements (e.g., circular checkboxes, unusual form controls).

1. **Use Approach A** for fields that were detected in form_structure.json
2. **Convert PDF to images** for visual analysis of missing fields
3. **Use zoom refinement** (from Approach B) for the missing fields
4. **Combine coordinates**: For fields from structure extraction, use `pdf_width`/`pdf_height`. For visually-estimated fields, you must convert image coordinates to PDF coordinates:
   - pdf_x = image_x * (pdf_width / image_width)
   - pdf_y = image_y * (pdf_height / image_height)
5. **Use a single coordinate system** in fields.json - convert all to PDF coordinates with `pdf_width`/`pdf_height`

---

## Step 2: Validate Before Filling

**Always validate bounding boxes before filling:**
`python scripts/check_bounding_boxes.py fields.json`

This checks for:
- Intersecting bounding boxes (which would cause overlapping text)
- Entry boxes that are too small for the specified font size

Fix any reported errors in fields.json before proceeding.

## Step 3: Fill the Form

The fill script auto-detects the coordinate system and handles conversion:
`python scripts/fill_pdf_form_with_annotations.py <input.pdf> fields.json <output.pdf>`

## Step 4: Verify Output

Convert the filled PDF to images and verify text placement:
`python scripts/convert_pdf_to_images.py <output.pdf> <verify_images/>`

If text is mispositioned:
- **Approach A**: Check that you're using PDF coordinates from form_structure.json with `pdf_width`/`pdf_height`
- **Approach B**: Check that image dimensions match and coordinates are accurate pixels
- **Hybrid**: Ensure coordinate conversions are correct for visually-estimated fields
