# PDF Processing Advanced Reference

This document contains advanced PDF processing features, detailed examples, and additional libraries not covered in the main skill instructions.

## pypdfium2 Library (Apache/BSD License)

### Overview
pypdfium2 is a Python binding for PDFium (Chromium's PDF library). It's excellent for fast PDF rendering, image generation, and serves as a PyMuPDF replacement.

### Render PDF to Images
```python
import pypdfium2 as pdfium
from PIL import Image

# Load PDF
pdf = pdfium.PdfDocument("document.pdf")

# Render page to image
page = pdf[0]  # First page
bitmap = page.render(
    scale=2.0,  # Higher resolution
    rotation=0  # No rotation
)

# Convert to PIL Image
img = bitmap.to_pil()
img.save("page_1.png", "PNG")

# Process multiple pages
for i, page in enumerate(pdf):
    bitmap = page.render(scale=1.5)
    img = bitmap.to_pil()
    img.save(f"page_{i+1}.jpg", "JPEG", quality=90)
```

### Extract Text with pypdfium2
```python
import pypdfium2 as pdfium

pdf = pdfium.PdfDocument("document.pdf")
for i, page in enumerate(pdf):
    textpage = page.get_textpage()
    text = textpage.get_text_range()
    print(f"Page {i+1} text length: {len(text)} chars")
```

## JavaScript Libraries

### pdf-lib (MIT License)

pdf-lib is a powerful JavaScript library for creating and modifying PDF documents in any JavaScript environment.

#### Load and Manipulate Existing PDF
```javascript
import { PDFDocument } from 'pdf-lib';
import fs from 'fs';

async function manipulatePDF() {
    // Load existing PDF
    const existingPdfBytes = fs.readFileSync('input.pdf');
    const pdfDoc = await PDFDocument.load(existingPdfBytes);

    // Get page count
    const pageCount = pdfDoc.getPageCount();
    console.log(`Document has ${pageCount} pages`);

    // Add new page
    const newPage = pdfDoc.addPage([600, 400]);
    newPage.drawText('Added by pdf-lib', {
        x: 100,
        y: 300,
        size: 16
    });

    // Save modified PDF
    const pdfBytes = await pdfDoc.save();
    fs.writeFileSync('modified.pdf', pdfBytes);
}
```

#### Create Complex PDFs from Scratch
```javascript
import { PDFDocument, rgb, StandardFonts } from 'pdf-lib';
import fs from 'fs';

async function createPDF() {
    const pdfDoc = await PDFDocument.create();

    // Add fonts
    const helveticaFont = await pdfDoc.embedFont(StandardFonts.Helvetica);
    const helveticaBold = await pdfDoc.embedFont(StandardFonts.HelveticaBold);

    // Add page
    const page = pdfDoc.addPage([595, 842]); // A4 size
    const { width, height } = page.getSize();

    // Add text with styling
    page.drawText('Invoice #12345', {
        x: 50,
        y: height - 50,
        size: 18,
        font: helveticaBold,
        color: rgb(0.2, 0.2, 0.8)
    });

    // Add rectangle (header background)
    page.drawRectangle({
        x: 40,
        y: height - 100,
        width: width - 80,
        height: 30,
        color: rgb(0.9, 0.9, 0.9)
    });

    // Add table-like content
    const items = [
        ['Item', 'Qty', 'Price', 'Total'],
        ['Widget', '2', '$50', '$100'],
        ['Gadget', '1', '$75', '$75']
    ];

    let yPos = height - 150;
    items.forEach(row => {
        let xPos = 50;
        row.forEach(cell => {
            page.drawText(cell, {
                x: xPos,
                y: yPos,
                size: 12,
                font: helveticaFont
            });
            xPos += 120;
        });
        yPos -= 25;
    });

    const pdfBytes = await pdfDoc.save();
    fs.writeFileSync('created.pdf', pdfBytes);
}
```

#### Advanced Merge and Split Operations
```javascript
import { PDFDocument } from 'pdf-lib';
import fs from 'fs';

async function mergePDFs() {
    // Create new document
    const mergedPdf = await PDFDocument.create();

    // Load source PDFs
    const pdf1Bytes = fs.readFileSync('doc1.pdf');
    const pdf2Bytes = fs.readFileSync('doc2.pdf');

    const pdf1 = await PDFDocument.load(pdf1Bytes);
    const pdf2 = await PDFDocument.load(pdf2Bytes);

    // Copy pages from first PDF
    const pdf1Pages = await mergedPdf.copyPages(pdf1, pdf1.getPageIndices());
    pdf1Pages.forEach(page => mergedPdf.addPage(page));

    // Copy specific pages from second PDF (pages 0, 2, 4)
    const pdf2Pages = await mergedPdf.copyPages(pdf2, [0, 2, 4]);
    pdf2Pages.forEach(page => mergedPdf.addPage(page));

    const mergedPdfBytes = await mergedPdf.save();
    fs.writeFileSync('merged.pdf', mergedPdfBytes);
}
```

### pdfjs-dist (Apache License)

PDF.js is Mozilla's JavaScript library for rendering PDFs in the browser.

#### Basic PDF Loading and Rendering
```javascript
import * as pdfjsLib from 'pdfjs-dist';

// Configure worker (important for performance)
pdfjsLib.GlobalWorkerOptions.workerSrc = './pdf.worker.js';

async function renderPDF() {
    // Load PDF
    const loadingTask = pdfjsLib.getDocument('document.pdf');
    const pdf = await loadingTask.promise;

    console.log(`Loaded PDF with ${pdf.numPages} pages`);

    // Get first page
    const page = await pdf.getPage(1);
    const viewport = page.getViewport({ scale: 1.5 });

    // Render to canvas
    const canvas = document.createElement('canvas');
    const context = canvas.getContext('2d');
    canvas.height = viewport.height;
    canvas.width = viewport.width;

    const renderContext = {
        canvasContext: context,
        viewport: viewport
    };

    await page.render(renderContext).promise;
    document.body.appendChild(canvas);
}
```

#### Extract Text with Coordinates
```javascript
import * as pdfjsLib from 'pdfjs-dist';

async function extractText() {
    const loadingTask = pdfjsLib.getDocument('document.pdf');
    const pdf = await loadingTask.promise;

    let fullText = '';

    // Extract text from all pages
    for (let i = 1; i <= pdf.numPages; i++) {
        const page = await pdf.getPage(i);
        const textContent = await page.getTextContent();

        const pageText = textContent.items
            .map(item => item.str)
            .join(' ');

        fullText += `\n--- Page ${i} ---\n${pageText}`;

        // Get text with coordinates for advanced processing
        const textWithCoords = textContent.items.map(item => ({
            text: item.str,
            x: item.transform[4],
            y: item.transform[5],
            width: item.width,
            height: item.height
        }));
    }

    console.log(fullText);
    return fullText;
}
```

#### Extract Annotations and Forms
```javascript
import * as pdfjsLib from 'pdfjs-dist';

async function extractAnnotations() {
    const loadingTask = pdfjsLib.getDocument('annotated.pdf');
    const pdf = await loadingTask.promise;

    for (let i = 1; i <= pdf.numPages; i++) {
        const page = await pdf.getPage(i);
        const annotations = await page.getAnnotations();

        annotations.forEach(annotation => {
            console.log(`Annotation type: ${annotation.subtype}`);
            console.log(`Content: ${annotation.contents}`);
            console.log(`Coordinates: ${JSON.stringify(annotation.rect)}`);
        });
    }
}
```

## Advanced Command-Line Operations

### poppler-utils Advanced Features

#### Extract Text with Bounding Box Coordinates
```bash
# Extract text with bounding box coordinates (essential for structured data)
pdftotext -bbox-layout document.pdf output.xml

# The XML output contains precise coordinates for each text element
```

#### Advanced Image Conversion
```bash
# Convert to PNG images with specific resolution
pdftoppm -png -r 300 document.pdf output_prefix

# Convert specific page range with high resolution
pdftoppm -png -r 600 -f 1 -l 3 document.pdf high_res_pages

# Convert to JPEG with quality setting
pdftoppm -jpeg -jpegopt quality=85 -r 200 document.pdf jpeg_output
```

#### Extract Embedded Images
```bash
# Extract all embedded images with metadata
pdfimages -j -p document.pdf page_images

# List image info without extracting
pdfimages -list document.pdf

# Extract images in their original format
pdfimages -all document.pdf images/img
```

### qpdf Advanced Features

#### Complex Page Manipulation
```bash
# Split PDF into groups of pages
qpdf --split-pages=3 input.pdf output_group_%02d.pdf

# Extract specific pages with complex ranges
qpdf input.pdf --pages input.pdf 1,3-5,8,10-end -- extracted.pdf

# Merge specific pages from multiple PDFs
qpdf --empty --pages doc1.pdf 1-3 doc2.pdf 5-7 doc3.pdf 2,4 -- combined.pdf
```

#### PDF Optimization and Repair
```bash
# Optimize PDF for web (linearize for streaming)
qpdf --linearize input.pdf optimized.pdf

# Remove unused objects and compress
qpdf --optimize-level=all input.pdf compressed.pdf

# Attempt to repair corrupted PDF structure
qpdf --check input.pdf
qpdf --fix-qdf damaged.pdf repaired.pdf

# Show detailed PDF structure for debugging
qpdf --show-all-pages input.pdf > structure.txt
```

#### Advanced Encryption
```bash
# Add password protection with specific permissions
qpdf --encrypt user_pass owner_pass 256 --print=none --modify=none -- input.pdf encrypted.pdf

# Check encryption status
qpdf --show-encryption encrypted.pdf

# Remove password protection (requires password)
qpdf --password=secret123 --decrypt encrypted.pdf decrypted.pdf
```

## Advanced Python Techniques

### pdfplumber Advanced Features

#### Extract Text with Precise Coordinates
```python
import pdfplumber

with pdfplumber.open("document.pdf") as pdf:
    page = pdf.pages[0]
    
    # Extract all text with coordinates
    chars = page.chars
    for char in chars[:10]:  # First 10 characters
        print(f"Char: '{char['text']}' at x:{char['x0']:.1f} y:{char['y0']:.1f}")
    
    # Extract text by bounding box (left, top, right, bottom)
    bbox_text = page.within_bbox((100, 100, 400, 200)).extract_text()
```

#### Advanced Table Extraction with Custom Settings
```python
import pdfplumber
import pandas as pd

with pdfplumber.open("complex_table.pdf") as pdf:
    page = pdf.pages[0]
    
    # Extract tables with custom settings for complex layouts
    table_settings = {
        "vertical_strategy": "lines",
        "horizontal_strategy": "lines",
        "snap_tolerance": 3,
        "intersection_tolerance": 15
    }
    tables = page.extract_tables(table_settings)
    
    # Visual debugging for table extraction
    img = page.to_image(resolution=150)
    img.save("debug_layout.png")
```

### reportlab Advanced Features

#### Create Professional Reports with Tables
```python
from reportlab.platypus import SimpleDocTemplate, Table, TableStyle, Paragraph
from reportlab.lib.styles import getSampleStyleSheet
from reportlab.lib import colors

# Sample data
data = [
    ['Product', 'Q1', 'Q2', 'Q3', 'Q4'],
    ['Widgets', '120', '135', '142', '158'],
    ['Gadgets', '85', '92', '98', '105']
]

# Create PDF with table
doc = SimpleDocTemplate("report.pdf")
elements = []

# Add title
styles = getSampleStyleSheet()
title = Paragraph("Quarterly Sales Report", styles['Title'])
elements.append(title)

# Add table with advanced styling
table = Table(data)
table.setStyle(TableStyle([
    ('BACKGROUND', (0, 0), (-1, 0), colors.grey),
    ('TEXTCOLOR', (0, 0), (-1, 0), colors.whitesmoke),
    ('ALIGN', (0, 0), (-1, -1), 'CENTER'),
    ('FONTNAME', (0, 0), (-1, 0), 'Helvetica-Bold'),
    ('FONTSIZE', (0, 0), (-1, 0), 14),
    ('BOTTOMPADDING', (0, 0), (-1, 0), 12),
    ('BACKGROUND', (0, 1), (-1, -1), colors.beige),
    ('GRID', (0, 0), (-1, -1), 1, colors.black)
]))
elements.append(table)

doc.build(elements)
```

## Complex Workflows

### Extract Figures/Images from PDF

#### Method 1: Using pdfimages (fastest)
```bash
# Extract all images with original quality
pdfimages -all document.pdf images/img
```

#### Method 2: Using pypdfium2 + Image Processing
```python
import pypdfium2 as pdfium
from PIL import Image
import numpy as np

def extract_figures(pdf_path, output_dir):
    pdf = pdfium.PdfDocument(pdf_path)
    
    for page_num, page in enumerate(pdf):
        # Render high-resolution page
        bitmap = page.render(scale=3.0)
        img = bitmap.to_pil()
        
        # Convert to numpy for processing
        img_array = np.array(img)
        
        # Simple figure detection (non-white regions)
        mask = np.any(img_array != [255, 255, 255], axis=2)
        
        # Find contours and extract bounding boxes
        # (This is simplified - real implementation would need more sophisticated detection)
        
        # Save detected figures
        # ... implementation depends on specific needs
```

### Batch PDF Processing with Error Handling
```python
import os
import glob
from pypdf import PdfReader, PdfWriter
import logging

logging.basicConfig(level=logging.INFO)
logger = logging.getLogger(__name__)

def batch_process_pdfs(input_dir, operation='merge'):
    pdf_files = glob.glob(os.path.join(input_dir, "*.pdf"))
    
    if operation == 'merge':
        writer = PdfWriter()
        for pdf_file in pdf_files:
            try:
                reader = PdfReader(pdf_file)
                for page in reader.pages:
                    writer.add_page(page)
                logger.info(f"Processed: {pdf_file}")
            except Exception as e:
                logger.error(f"Failed to process {pdf_file}: {e}")
                continue
        
        with open("batch_merged.pdf", "wb") as output:
            writer.write(output)
    
    elif operation == 'extract_text':
        for pdf_file in pdf_files:
            try:
                reader = PdfReader(pdf_file)
                text = ""
                for page in reader.pages:
                    text += page.extract_text()
                
                output_file = pdf_file.replace('.pdf', '.txt')
                with open(output_file, 'w', encoding='utf-8') as f:
                    f.write(text)
                logger.info(f"Extracted text from: {pdf_file}")
                
            except Exception as e:
                logger.error(f"Failed to extract text from {pdf_file}: {e}")
                continue
```

### Advanced PDF Cropping
```python
from pypdf import PdfWriter, PdfReader

reader = PdfReader("input.pdf")
writer = PdfWriter()

# Crop page (left, bottom, right, top in points)
page = reader.pages[0]
page.mediabox.left = 50
page.mediabox.bottom = 50
page.mediabox.right = 550
page.mediabox.top = 750

writer.add_page(page)
with open("cropped.pdf", "wb") as output:
    writer.write(output)
```

## Performance Optimization Tips

### 1. For Large PDFs
- Use streaming approaches instead of loading entire PDF in memory
- Use `qpdf --split-pages` for splitting large files
- Process pages individually with pypdfium2

### 2. For Text Extraction
- `pdftotext` is fastest for plain text extraction
- Use pdfplumber for structured data and tables
- Avoid `pypdf.extract_text()` for very large documents

### 3. For Image Extraction
- `pdfimages` is much faster than rendering pages
- Use low resolution for previews, high resolution for final output

### 4. For Form Filling
- pdf-lib maintains form structure better than most alternatives
- Pre-validate form fields before processing

### 5. Memory Management
```python
# Process PDFs in chunks
def process_large_pdf(pdf_path, chunk_size=10):
    reader = PdfReader(pdf_path)
    total_pages = len(reader.pages)
    
    for start_idx in range(0, total_pages, chunk_size):
        end_idx = min(start_idx + chunk_size, total_pages)
        writer = PdfWriter()
        
        for i in range(start_idx, end_idx):
            writer.add_page(reader.pages[i])
        
        # Process chunk
        with open(f"chunk_{start_idx//chunk_size}.pdf", "wb") as output:
            writer.write(output)
```

## Troubleshooting Common Issues

### Encrypted PDFs
```python
# Handle password-protected PDFs
from pypdf import PdfReader

try:
    reader = PdfReader("encrypted.pdf")
    if reader.is_encrypted:
        reader.decrypt("password")
except Exception as e:
    print(f"Failed to decrypt: {e}")
```

### Corrupted PDFs
```bash
# Use qpdf to repair
qpdf --check corrupted.pdf
qpdf --replace-input corrupted.pdf
```

### Text Extraction Issues
```python
# Fallback to OCR for scanned PDFs
import pytesseract
from pdf2image import convert_from_path

def extract_text_with_ocr(pdf_path):
    images = convert_from_path(pdf_path)
    text = ""
    for i, image in enumerate(images):
        text += pytesseract.image_to_string(image)
    return text
```

## License Information

- **pypdf**: BSD License
- **pdfplumber**: MIT License
- **pypdfium2**: Apache/BSD License
- **reportlab**: BSD License
- **poppler-utils**: GPL-2 License
- **qpdf**: Apache License
- **pdf-lib**: MIT License
- **pdfjs-dist**: Apache License