---
name: pdf
description: Use this skill whenever the user wants to do anything with PDF files. This includes reading or extracting text/tables from PDFs, combining or merging multiple PDFs into one, splitting PDFs apart, rotating pages, adding watermarks, creating new PDFs, filling PDF forms, encrypting/decrypting PDFs, extracting images, and OCR on scanned PDFs to make them searchable. If the user mentions a .pdf file or asks to produce one, use this skill.
license: Complete terms in LICENSE.txt
---

# PDF Processing Guide

## Overview

This guide covers essential PDF processing operations using Python libraries and command-line tools. For advanced features, JavaScript libraries, and detailed examples, see REFERENCE.md. If you need to fill out a PDF form, read FORMS.md and follow its instructions.

## Quick Start

```python
from pypdf import PdfReader, PdfWriter

# Read a PDF
reader = PdfReader("document.pdf")
print(f"Pages: {len(reader.pages)}")

# Extract text
text = ""
for page in reader.pages:
    text += page.extract_text()
```

## Python Libraries

### pypdf - Basic Operations

#### Merge PDFs
```python
from pypdf import PdfWriter, PdfReader

writer = PdfWriter()
for pdf_file in ["doc1.pdf", "doc2.pdf", "doc3.pdf"]:
    reader = PdfReader(pdf_file)
    for page in reader.pages:
        writer.add_page(page)

with open("merged.pdf", "wb") as output:
    writer.write(output)
```

#### Split PDF
```python
reader = PdfReader("input.pdf")
for i, page in enumerate(reader.pages):
    writer = PdfWriter()
    writer.add_page(page)
    with open(f"page_{i+1}.pdf", "wb") as output:
        writer.write(output)
```

#### Extract Metadata
```python
reader = PdfReader("document.pdf")
meta = reader.metadata
print(f"Title: {meta.title}")
print(f"Author: {meta.author}")
print(f"Subject: {meta.subject}")
print(f"Creator: {meta.creator}")
```

#### Rotate Pages
```python
reader = PdfReader("input.pdf")
writer = PdfWriter()

page = reader.pages[0]
page.rotate(90)  # Rotate 90 degrees clockwise
writer.add_page(page)

with open("rotated.pdf", "wb") as output:
    writer.write(output)
```

### pdfplumber - Text and Table Extraction

#### Extract Text with Layout
```python
import pdfplumber

with pdfplumber.open("document.pdf") as pdf:
    for page in pdf.pages:
        text = page.extract_text()
        print(text)
```

#### Extract Tables
```python
with pdfplumber.open("document.pdf") as pdf:
    for i, page in enumerate(pdf.pages):
        tables = page.extract_tables()
        for j, table in enumerate(tables):
            print(f"Table {j+1} on page {i+1}:")
            for row in table:
                print(row)
```

#### Advanced Table Extraction
```python
import pandas as pd

with pdfplumber.open("document.pdf") as pdf:
    all_tables = []
    for page in pdf.pages:
        tables = page.extract_tables()
        for table in tables:
            if table:  # Check if table is not empty
                df = pd.DataFrame(table[1:], columns=table[0])
                all_tables.append(df)

# Combine all tables
if all_tables:
    combined_df = pd.concat(all_tables, ignore_index=True)
    combined_df.to_excel("extracted_tables.xlsx", index=False)
```

### reportlab - Create PDFs

#### Basic PDF Creation
```python
from reportlab.lib.pagesizes import letter
from reportlab.pdfgen import canvas

c = canvas.Canvas("hello.pdf", pagesize=letter)
width, height = letter

# Add text
c.drawString(100, height - 100, "Hello World!")
c.drawString(100, height - 120, "This is a PDF created with reportlab")

# Add a line
c.line(100, height - 140, 400, height - 140)

# Save
c.save()
```

#### Create PDF with Multiple Pages
```python
from reportlab.lib.pagesizes import letter
from reportlab.platypus import SimpleDocTemplate, Paragraph, Spacer, PageBreak
from reportlab.lib.styles import getSampleStyleSheet

doc = SimpleDocTemplate("report.pdf", pagesize=letter)
styles = getSampleStyleSheet()
story = []

# Add content
title = Paragraph("Report Title", styles['Title'])
story.append(title)
story.append(Spacer(1, 12))

body = Paragraph("This is the body of the report. " * 20, styles['Normal'])
story.append(body)
story.append(PageBreak())

# Page 2
story.append(Paragraph("Page 2", styles['Heading1']))
story.append(Paragraph("Content for page 2", styles['Normal']))

# Build PDF
doc.build(story)
```

#### Subscripts and Superscripts

**IMPORTANT**: Never use Unicode subscript/superscript characters (₀₁₂₃₄₅₆₇₈₉, ⁰¹²³⁴⁵⁶⁷⁸⁹) in ReportLab PDFs. The built-in fonts do not include these glyphs, causing them to render as solid black boxes.

Instead, use ReportLab's XML markup tags in Paragraph objects:
```python
from reportlab.platypus import Paragraph
from reportlab.lib.styles import getSampleStyleSheet

styles = getSampleStyleSheet()

# Subscripts: use <sub> tag
chemical = Paragraph("H<sub>2</sub>O", styles['Normal'])

# Superscripts: use <super> tag
squared = Paragraph("x<super>2</super> + y<super>2</super>", styles['Normal'])
```

For canvas-drawn text (not Paragraph objects), manually adjust font the size and position rather than using Unicode subscripts/superscripts.

## Command-Line Tools

### pdftotext (poppler-utils)
```bash
# Extract text
pdftotext input.pdf output.txt

# Extract text preserving layout
pdftotext -layout input.pdf output.txt

# Extract specific pages
pdftotext -f 1 -l 5 input.pdf output.txt  # Pages 1-5
```

### qpdf
```bash
# Merge PDFs
qpdf --empty --pages file1.pdf file2.pdf -- merged.pdf

# Split pages
qpdf input.pdf --pages . 1-5 -- pages1-5.pdf
qpdf input.pdf --pages . 6-10 -- pages6-10.pdf

# Rotate pages
qpdf input.pdf output.pdf --rotate=+90:1  # Rotate page 1 by 90 degrees

# Remove password
qpdf --password=mypassword --decrypt encrypted.pdf decrypted.pdf
```

### pdftk (if available)
```bash
# Merge
pdftk file1.pdf file2.pdf cat output merged.pdf

# Split
pdftk input.pdf burst

# Rotate
pdftk input.pdf rotate 1east output rotated.pdf
```

## Common Tasks

### Extract Text from Scanned PDFs
```python
# Requires: pip install pytesseract pdf2image
import pytesseract
from pdf2image import convert_from_path

# Convert PDF to images
images = convert_from_path('scanned.pdf')

# OCR each page
text = ""
for i, image in enumerate(images):
    text += f"Page {i+1}:\n"
    text += pytesseract.image_to_string(image)
    text += "\n\n"

print(text)
```

### Add Watermark
```python
from pypdf import PdfReader, PdfWriter

# Create watermark (or load existing)
watermark = PdfReader("watermark.pdf").pages[0]

# Apply to all pages
reader = PdfReader("document.pdf")
writer = PdfWriter()

for page in reader.pages:
    page.merge_page(watermark)
    writer.add_page(page)

with open("watermarked.pdf", "wb") as output:
    writer.write(output)
```

### Extract Images
```bash
# Using pdfimages (poppler-utils)
pdfimages -j input.pdf output_prefix

# This extracts all images as output_prefix-000.jpg, output_prefix-001.jpg, etc.
```

### Password Protection
```python
from pypdf import PdfReader, PdfWriter

reader = PdfReader("input.pdf")
writer = PdfWriter()

for page in reader.pages:
    writer.add_page(page)

# Add password
writer.encrypt("userpassword", "ownerpassword")

with open("encrypted.pdf", "wb") as output:
    writer.write(output)
```

## Quick Reference

| Task | Best Tool | Command/Code |
|------|-----------|--------------|
| Merge PDFs | pypdf | `writer.add_page(page)` |
| Split PDFs | pypdf | One page per file |
| Extract text | pdfplumber | `page.extract_text()` |
| Extract tables | pdfplumber | `page.extract_tables()` |
| Create PDFs | reportlab | Canvas or Platypus |
| Command line merge | qpdf | `qpdf --empty --pages ...` |
| OCR scanned PDFs | pytesseract | Convert to image first |
| Fill PDF forms | pdf-lib or pypdf (see FORMS.md) | See FORMS.md |

## Next Steps

- For advanced pypdfium2 usage, see REFERENCE.md
- For JavaScript libraries (pdf-lib), see REFERENCE.md
- If you need to fill out a PDF form, follow the instructions in FORMS.md
- For troubleshooting guides, see REFERENCE.md
